---
name: matter-workspace
description: >
  Manage matter workspaces — new, list, switch, close, or detach (practice-level).
  Use when working across multiple clients or matters in private practice and you
  need to create, list, switch, close, or detach the active matter so context from
  one engagement doesn't leak into another.
argument-hint: "<new | list | switch | close | none> [slug]"
---

# /matter-workspace

Practitioners work across multiple clients and matters. A matter workspace keeps one client or engagement's context separate from every other. This skill manages those workspaces.

## Subcommands

- `/product-legal:matter-workspace new <slug>` — create a new matter workspace, run a short intake, write `matter.md`
- `/product-legal:matter-workspace list` — list matters with status and active flag
- `/product-legal:matter-workspace switch <slug>` — set the active matter
- `/product-legal:matter-workspace close <slug>` — archive a matter (move to `~/.claude/plugins/config/claude-for-legal/product-legal/matters/_archived/`, never delete)
- `/product-legal:matter-workspace none` — detach from any active matter, work at practice-level only

## Instructions

1. Read `~/.claude/plugins/config/claude-for-legal/product-legal/CLAUDE.md` — confirm the `## Matter workspaces` section is populated. If `Enabled` is `✗`, tell the user: "Matter workspaces are off — you're configured as an in-house practice with one client, so the plugin works from practice-level context automatically. If you actually work across multiple clients, re-run `/product-legal:cold-start-interview --redo` and select a private-practice setting. Otherwise, you don't need `/matter-workspace` at all." Don't error — the disabled state is the expected one for in-house users.
2. Apply the storage layout and subcommand logic below.
3. Dispatch on the first token of `$ARGUMENTS`:
   - `new` → run the intake interview, write `~/.claude/plugins/config/claude-for-legal/product-legal/matters/<slug>/matter.md`, seed `history.md` and `notes.md`.
   - `list` → enumerate `~/.claude/plugins/config/claude-for-legal/product-legal/matters/*/matter.md`, print a table, mark the active matter.
   - `switch` → update the `Active matter:` line in the practice-level CLAUDE.md.
   - `close` → move `~/.claude/plugins/config/claude-for-legal/product-legal/matters/<slug>/` to `~/.claude/plugins/config/claude-for-legal/product-legal/matters/_archived/<slug>/`, log the close date in `history.md`.
   - `none` → set `Active matter:` to `none — practice-level context only`.
4. Show the user what changed and confirm before writing.

## Notes

- This skill never reads across matters unless `Cross-matter context` is `on` in the practice-level CLAUDE.md.
- Archiving is not deletion — closed matters remain readable for retention/conflicts purposes.
- Slugs are lowercase with hyphens. If a slug is reused across archived and active, the archived one is preserved under `_archived/<slug>/`.

---

# Matter Workspace

Multi-client practitioners (private practice — solo, small firm, large firm) work across many matters. Context from one must not leak into another. This skill is the thin file-management layer that makes that true.

**Default state is off.** In-house users never see this — they run at practice-level only. Matter workspaces turn on at cold-start for private-practice users, or by editing `## Matter workspaces` in the practice-level CLAUDE.md. If `Enabled` is `✗`, this skill does not run; the `/matter-workspace` command explains the disabled state and suggests `/cold-start-interview --redo` for users who actually need matter isolation.

## Storage layout

All matter data lives under:

```
~/.claude/plugins/config/claude-for-legal/product-legal/
├── CLAUDE.md                       # practice-level practice profile
└── matters/
    ├── <slug>/
    │   ├── matter.md               # client, counterparty, matter type, key facts, overrides
    │   ├── history.md              # dated log of events, decisions, drafts, reviews
    │   ├── notes.md                # free-form working notes
    │   └── outputs/                # skill outputs for this matter (optional subfolder)
    └── _archived/
        └── <slug>/                 # closed matters — readable but not active
```

Slugs are lowercase with hyphens. Examples: `acme-msa-2026`, `zenith-renewal`, `vendor-xyz-nda`.

## Active matter is in the practice CLAUDE.md

The `Active matter:` line under `## Matter workspaces` in the practice-level CLAUDE.md is the single source of truth. Switching a matter edits that line. No separate state file.

## Subcommand logic

### `new <slug>`

1. Confirm slug is not already present in `matters/<slug>/` or `matters/_archived/<slug>/`. If reused, ask the user to pick a different slug.
2. Run the intake interview:
   - **Client** (the party we represent, or the internal business unit if in-house)
   - **Counterparty** (the other side — may be multiple)
   - **Matter type** (read the plugin's practice profile for typical categories; for product-legal: launch | feature review | marketing claim review | risk deep dive | product area (standing) | other)
   - **Confidentiality level** (standard | heightened | clean-team — heightened prompts extra care in cross-matter settings)
   - **Key facts** (2–5 sentences: what this matter is about, who the stakeholders are, what's at stake)
   - **Matter-specific overrides to the practice playbook** (e.g., "client requires 24-month LoL cap not 12", "counterparty is a strategic partner — relationship-preserving tone")
   - **Related matters** (slugs of any connected matters)
3. Write `matters/<slug>/matter.md` using the template below.
4. Seed `matters/<slug>/history.md` with a single "Opened" entry.
5. Create an empty `matters/<slug>/notes.md`.
6. Do **not** auto-switch to the new matter. Ask: "Want to switch to `<slug>` now? (`/product-legal:matter-workspace switch <slug>`)"

### `list`

Enumerate `matters/*/matter.md`. Read each file's front-matter or first few lines to extract status. Print a table:

| Slug | Client | Matter type | Status | Opened | Active |
|---|---|---|---|---|---|

Mark the currently-active matter with `*`. Include `_archived/*` under a separate "Archived" heading if any exist.

### `switch <slug>`

1. Confirm `matters/<slug>/matter.md` exists. If not, offer `/product-legal:matter-workspace new <slug>`.
2. Edit the `Active matter:` line in the practice-level CLAUDE.md to `Active matter: <slug>`.
3. Show the user the matter.md summary so they can confirm they're on the right matter.

### `close <slug>`

1. Confirm `matters/<slug>/` exists.
2. Append a "Closed" entry to `matters/<slug>/history.md` with today's date.
3. Move `matters/<slug>/` → `matters/_archived/<slug>/`.
4. If the closed matter was the active matter, set `Active matter:` to `none — practice-level context only`.

### `none`

Set `Active matter:` in the practice-level CLAUDE.md to `none — practice-level context only`. Confirm with the user.

## `matter.md` template

```markdown
[WORK-PRODUCT HEADER — per plugin config ## Outputs — differs by role; see `## Who's using this` in the practice-level CLAUDE.md]

# Matter: [Client] — [short description]

**Slug:** [slug]
**Opened:** [YYYY-MM-DD]
**Status:** active
**Confidentiality:** [standard / heightened / clean-team]

---

## Parties

**Client:** [name]
**Counterparty:** [name(s)]

## Matter type

[vendor MSA | customer agreement | NDA | SaaS subscription | amendment | renewal | other — with one-line rationale]

## Key facts

[2–5 sentences. What this matter is about. Who the stakeholders are. What's at stake. What makes it different from the default playbook.]

## Matter-specific overrides

*Any deviation from the practice-level playbook that applies to this matter and only this matter.*

- [e.g., "LoL cap: client requires 24 months, not house standard 12."]
- [e.g., "Tone: relationship-preserving — counterparty is a strategic partner."]
- [e.g., "Governing law: must be English law, not Delaware."]

## Related matters

- [slug — one line why related]

## Notes on confidentiality

[If heightened or clean-team, describe why. Who may see matter files. Whether cross-matter context is permissible even if globally on.]
```

## `history.md` seed

```markdown
# History: [Client] — [short description]

Append-only event log. Most recent at top.

---

## [YYYY-MM-DD] — Matter opened

Intake completed. Slug: `[slug]`. Status: active.
[Any initial context worth preserving beyond matter.md — e.g., "Opened in response to inbound MSA draft from [counterparty]."]
```

## Cross-matter context

The practice-level CLAUDE.md has a `Cross-matter context:` flag. When it's `off` (the default), a skill working in matter A **never reads** files in `matters/B/` for any other `B`. Period. This is the confidentiality guarantee the setting exists to provide.

When it's `on`, a skill may read files across matter folders only when the user explicitly asks it to (e.g., "compare our position on liability caps across the last five vendor matters"). Even when `on`, the default is to load only the active matter unless the user asks for a cross-matter view.

## What this skill does not do

- **Run a conflicts check.** Conflicts are the practitioner's/firm's job; the intake captures what the user declares.
- **Enforce retention.** Closing archives a matter; it does not delete. Retention policy is out of scope.
- **Auto-route outputs.** The substantive skill decides where to write; this skill tells it *which folder* is active, not what to put in it.
- **Decide whether cross-matter is appropriate.** It reads the flag and obeys.
